17 min read

MVP stage

17 min read
54 min remaining

Plenty of founders treat the MVP stage as a construction phase, but the MVP stage is still fundamentally an evidence-gathering exercise. The difference is that you are now gathering evidence about the solution instead of the problem space; specifically, whether a real, identifiable group of people finds it valuable enough to use it, return to it, pay for it, and/or tell others about it.

MVP stage goals

As the founder of an AI-native startup, your goal is to translate a validated problem into a working product that real users will actually use. This is not the full version with every roadmap feature but the smallest, most focused iteration of your idea that puts a real solution in front of real users and generates real evidence of product-market fit.

At the same time, how you build now determines what's possible later. This means that the MVP stage has a second, equally important goal of moving fast without accruing the type of technical debt that compounds–and will haunt you the moment real users arrive in meaningful numbers.

And finally, investing in persistent context from day one is what keeps AI a force multiplier instead of a source of entropy. In an AI-native startup, your codebase is something you collaborate with AI on session after session, which makes legibility foundational. Founders who skip specs, architectural decisions, and context files (like CLAUDE.md) hit a predictable wall where every new session requires re-explaining the codebase and AI-generated changes drift from the original vision.

MVP stage exit criteria

The MVP stage exit condition is genuine evidence of product-market fit: proof that a specific, identifiable group of users has found the product valuable enough to return to it (retention), pay for it (revenue), or tell others about it (referral).

MVP stage challenges

In the MVP stage, a founder's prime directives are speed and judgment. The challenges here center on whether you can build the right thing, the right way, fast enough to matter, without cutting corners that will cost you later.

Agentic technical debt

The challenge: Because AI essentially removes every natural bottleneck that once controlled what reaches production, speed is guaranteed. But when speed is the only variable that founders factor into their MVP build, they risk accruing technical debt they'll struggle to pay off.

Some technical debt is appropriate at the MVP stage, with the understanding that it must be managed before scaling. It builds gradually and can be cleared over time or in a dedicated sprint. AI technical debt, however, compounds.

Without specs and architectural constraints written down somewhere the AI can read, each session re-derives foundational decisions from scratch, and those decisions drift. You end up with a codebase that has no coherent mental model behind it, not because any single piece is bad, but because the pieces were never designed to fit together. That's a real problem, and it does tend to surface late.

Falling for false product-market fit

The challenge: AI tools can generate impressive early numbers, but these are not a guarantee that the market needs your product.

Early momentum is one of the most psychologically powerful experiences a founder can have. After weeks or months of validation work and careful, disciplined building, shipping a product feels like confirmation that you were right all along.

Agentic coding tools can help you reach this moment faster than ever before, but early traction is not the same as product-market fit. Launch energy is generated from ephemeral forces, like your founder's friends, prospective buyers at your investor's other portfolio companies, or a Hacker News headline that drives a spike. Unfortunately, none of these reliably predicts what happens at week six or week twelve when that initial boost has faded.

Zero-friction scope creep

The challenge: When building feels effortless and is nearly free, there's always one more cool feature to add or one more edge case to handle. This scope creep can do more harm than good.

Scope creep has always been a startup risk. The difference now is that the traditional forcing function against it–the real cost of engineering time–no longer exists in the same way when adding a feature takes an afternoon instead of a sprint.

The challenge here is that each individual addition is defensible. Of course the product should handle that edge case; of course users will want that workflow. These don't feel like scope creep in the moment because each one takes so little effort to build with agentic coding, but as your product sprawls beyond its original boundaries you risk losing direction and momentum.

The antidote is a written scope definition created before building begins, describing what the product does, what it deliberately does not do, and the specific evidence from real users that would justify adding something new. This moves the decision point from "should we build this?" to "a critical mass of users have told us they can't get value from the product without this?"

Insecure by inexperience

The challenge: Founders using AI tools to rush applications to market without first understanding fundamental security principles end up exposing their users to preventable risks.

The hard truth is that agentic coding tools generate code that works, not code that is inherently secure. Functional code is easy, because either the feature works or it doesn't. Security vulnerabilities are invisible until they're exploited, which means there's no natural feedback loop to alert a first-time founder that something is wrong. Shipping a live MVP to real users, however, means real data, real exposure, and real consequences if something goes wrong.

Slighting security isn't brand new to AI-native projects. Bootstrapped startups in every era often delayed security considerations until late in the build, sometimes waiting until the verge of production launch. A security review before any user touches your app or solution is the minimum responsible threshold for releasing a minimum viable product into the world.

How Claude can help MVP stage founders

Define your architecture before you build

Before Claude Code writes a line of production code, use Claude to define and document the architectural decisions that will govern everything built in this stage: the patterns to follow, the dependencies to avoid, the tradeoffs being made and why. This output will serve as a focused architectural context document and establish the guardrails that Claude Code will operate inside.

Without this context, each session starts from scratch and Claude Code is forced to infer its own structural assumptions. Letting Claude Code build without guardrails produces a codebase that will be functional but structurally incoherent, and iterating on and scaling incoherent codebases is ultimately a waste of time and tokens. Sooner or later there's a point where the code inevitably collapses, forcing you to rebuild from scratch.

  • Exercise: Before opening Claude Code, open Claude and describe what you're building: the core problem it solves, the users it serves, and the scale you realistically expect in the next six months. Ask it to help you define the architectural principles that should govern your MVP build, the dependencies to avoid given your constraints, and the tradeoffs you're consciously accepting at this stage.

Next, save this output as CLAUDE.md markdown file(s) (opens in new tab). This is your architectural context document: the first artifact of your build, and the one every subsequent session depends on. CLAUDE.md files serve as project-level instructions for Claude Code, providing project-specific context and instructions that are automatically read by the Agent SDK when it runs in a directory. Functionally, they are persistent "memory" for your project.

Define and enforce your MVP scope

Scope creep without friction is one of the defining failure modes of AI-era MVPs. Just as you defined and documented your product's application architecture, you also need to define your MVP's scope before a single feature gets built.

Claude can help you create a scope document that describes what your MVP product does, what it deliberately does not do, and feature amendment criteria: what specific evidence from real users would justify adding something new at this point.

When new feature ideas surface—and they surely will—you use Claude to pressure-test whether it's genuine signal from users or founder enthusiasm dressed up as product thinking.

Build your MVP with Claude Code

Once architecture and scope are defined, Claude Code becomes the primary MVP build tool. Use it to generate, test, debug, and iterate on your codebase, but treat each session as an execution of product decisions you have already made, not as an opportunity to throw in some new ones.

Start each Claude Code session by (1) revisiting your scope document and (2) providing the model with your CLAUDE.md architectural context document. End each session by updating it with any decisions the session surfaced. The goal is a codebase whose structure you can explain, not just a codebase that runs.

  • Exercise: Create a simple session template for your Claude Code work that includes the architectural context document, the specific task for this session, and any constraints or patterns to observe. At the end of each session, add a brief log entry to the context document that details what was built, what decisions were made, and what assumptions the session introduced. Five minutes of documentation per session is cheap insurance against architectural drift that compounds into an unmanageable codebase.

Security review before any user touches it

As an AI-native startup founder, your responsibility is to know what's in your codebase, understand any potential exposure vectors, and not ship obvious vulnerabilities to real users who are trusting you with their data.

Claude can do a useful first-pass security review of AI-generated code and will catch a meaningful fraction of common vulnerabilities. It's a good habit to build into the loop before shipping. It is not a substitute for security tooling, however, or, at higher stakes, a human reviewer—and founders who treat it as one are the ones who end up in the breach stories.

Claude Code Security (opens in new tab) goes further: it scans codebases for security vulnerabilities and suggests targeted patches for human review, surfacing issues that traditional methods often miss.

Note: At the time of this ebook's publication, Claude Code Security is a limited beta release so check current availability before building it into your workflow.

  • Exercise: Before deploying to any real users, run your core application code through Claude with a specific brief: review for authentication and session handling, data exposure in API responses, input validation and injection risks, and dependencies with known vulnerabilities. Treat every item it surfaces as a required fix, not a suggestion. If Claude Code Security is available, run a full scan and apply the same standard to everything it flags.

Build your measurement framework before launch

The founders who mis-identify early traction as product-market fit are typically the same ones who started tracking data after launch, using metrics chosen to assess what was working rather than to surface what wasn't. The antidote is to establish your measurement framework before the first user shows up.

Use Claude to define which metrics matter for your specific product, what the benchmarks are, and what patterns in the data would constitute genuine product-market fit versus flattering noise. Specifically: set your retention benchmarks, your activation criteria, and your Day 7 and Day 30 targets before releasing your MVP.

Next, define what a false positive looks like for your specific product: signups without activation, revenue without retention, or initial enthusiasm without repeat usage, for example. When the data arrives, ask Claude to make the adversarial case against your own traction: what would a skeptic say about these numbers?

Manage discovery and user feedback logistics

Once real users are in the product, the operational layer expands fast. Claude Cowork handles the important-but-tedious work like building and maintaining user contact lists, running outreach sequences, scheduling feedback sessions, triaging bug reports, and tracking iteration cycles. The same MCP integrations that managed discovery logistics in the Idea stage apply here.

Keep a human in the collection loop for nuanced exploration of user feedback. A user saying, for example, "this is great but I wish it could also...," requires interpretation: Is it a core need or a nice-to-have? Is it specific to this customer or representative of a segment? Is the missing feature the real problem, or is something upstream in the onboarding? No tool can answer those questions.

  • Exercise: Configure Claude Cowork to run your MVP-stage feedback loop: draft outreach to your early user list, schedule feedback sessions, design structured intake process for bug reports and feature requests, and write up a weekly synthesis of what's come in. Review the synthesis yourself first; after that, you can ask Claude to analyze the information to catch any significant points you may have overlooked.

Iterate toward evidence, not toward completeness

The MVP stage ends when you have genuine evidence of product-market fit, no matter how "finished" the product feels. Declaring that you've achieved product-market fit and are now ready to move on from the MVP phase to the Launch stage is ultimately a judgement exercise that combines founder intuition with collected evidence. There are some useful litmus tests, though:

  • The Sean Ellis test: (opens in new tab) Ask your active users: "How would you feel if you could no longer use this product?" If more than 40% answer "very disappointed," that's a meaningful PMF indicator.
  • The effort test: Pre-product-market fit, retention requires constant intervention, including frequent outreach, incentives, personal follow-up, and a heroic founder energy expended to keep users engaged. Post product-market fit, the product starts doing that work on its own. When things begin pulling instead of pushing, that shift in effort is one of the clearest signals that something real has changed.

Ultimately, no single data point confirms product-market fit because it's a pattern that has to hold across multiple iteration cycles before you can definitively call it.

Pivot when the evidence demands it

What if, even after investing all this work, you just can't seem to arrive at product-market fit? The fact that your results don't confirm the direction you started from is not failure, it's the system working: the MVP stage is designed to surface this information before you over-invest in the wrong answer.

When the data doesn't support your current product, use Claude to work through what that data is telling you.

  • Exploring alternative customer segments. Perhaps the users who aren't converting were never the right target to begin with. Often the right audience is already in your data, just underweighted.
  • Adjusting your product's value prop. Maybe you have the correct audience but your MVP is just not resonating with users. An adjustment to onboarding, messaging, or core feature emphasis can potentially fix this without changing what you've built.

Stay open to the possibility that the disconnect may run deep enough to require a more fundamental change

  • Exercise: If you've completed three or more iteration cycles without meaningful movement toward your product-market fit benchmarks, use Claude to run a diagnostic before deciding what to do next. Feed it your retention data, your user feedback, and your original problem hypothesis, and ask it three questions:
    • Is there a segment in this data responding differently than the rest?
    • Is the gap between designed value and experienced value a positioning problem or a product problem?
    • What would have to be true for the current product to find genuine PMF, and is that scenario realistic given what you're seeing?

Let the answers determine whether you adjust, pivot, or return to the Idea stage.