Same job, new rules
6 min readIn the AI era, the founder's job hasn't changed: find a real problem, build something that solves it, and scale it into a company that matters. What's changed is the path to get there. Across the four stages—Idea, MVP, Launch, and Scale—AI compresses quarters into weeks.
Validation cycles that used to take months now take afternoons. A working prototype no longer requires a co-founder with the right stack; it requires a clear problem and a few focused sessions with a coding agent. Launch readiness compresses from a pre-launch scramble into a continuous workstream. And at scale, the operational weight that used to force early hires into firefighting roles can increasingly be handed off to AI, freeing your team to spend their attention on the judgment calls that become your moat.
The bottlenecks are no longer what you can build, but what you choose to build.
Resources
Building with Claude
- Building AI Agents for Startups: (opens in new tab) Shares how startups use agents to become less founder-dependent as they scale.
- Claude Code docs: (opens in new tab) Carries builders from initial installation to advanced agentic workflows. Pro-tip: get started with the "How Claude Code works" overview.
- Claude Code best practices: (opens in new tab) Covers patterns that have worked inside Anthropic and across engineering teams — context management, permissions, planning, and verification workflows.
- Using CLAUDE.md files: (opens in new tab) Walks through how to configure Claude Code for your specific codebase. Essential reading for MVP-stage founders setting up their development environment.
- Claude Code power user tips: (opens in new tab) Highlights workflow patterns from the Claude Code team itself, including parallel sessions and verification loops.
- Get started with Claude Cowork: (opens in new tab) Shares how teams can set up Claude Cowork and start implementing skills, plugins, and other features that scale its impact across your startup.
- Tutorials: claude.com/resources/tutorials (opens in new tab) offers a searchable list of hands-on walkthroughs for specific tasks.
Founder stories
- How three YC startups built their companies with Claude Code: (opens in new tab) Examining how HumanLayer (F24), Ambral (W25), and Vulcan Technologies (S25) used Claude to get prototypes to market fast and scale AI-powered platforms with agentic coding workflows.
- GC AI (opens in new tab)'s founders used domain expertise to build a responsive, Claude-powered legal platform for how in-house teams actually work: company-specific playbooks, cross-functional stakeholders, and variable risk tolerance thresholds
- Carta Healthcare (opens in new tab) uses Claude to power their clinical abstraction platform, processing 22,000 surgical cases per year and reducing data abstraction time by 66%.
- Anything (opens in new tab), powered by Claude and the Agent SDK, has helped 1.5 million users turn ideas into working software products without writing code, including a non-technical founder who built and is already selling a full recruiting platform. Anything's AI agent handles the full build so solopreneurs can double down on their domain expertise.
- Cogent (opens in new tab) is an applied AI lab building agents to automate critical enterprise security tasks. The startup uses Claude as the reasoning layer for agents that automate investigation, prioritization, and remediation across the full vulnerability lifecycle.
- Airtree (opens in new tab) uses Claude Cowork as the center of its operations infrastructure, uniting data that used to be scattered across a dozen different tools and teams. Now, when one person builds a workflow automation with skills, everyone in the organization can use it to do all the things on their to-do list that never got done.
- Duvo (opens in new tab) builds AI agents that run procurement, supply chain, and category management processes across ERPs, supplier portals, spreadsheets, email, and even phone calls. Duvo is built entirely on Claude, using the Agent SDK to orchestrate across workflows where every API call runs under Anthropic's Zero Data Retention mode.
- Zingage (opens in new tab) is an AI agent platform built for 24/7 automated operations for home-care agencies. The startup uses Claude's structured tool calling to orchestrate across an EMR and multiple communication channels while safeguarding PHI, and Claude's contextual reasoning to build agents that can give nuanced, patient-tailored outcomes rather than pattern-matching to the most common response.
- Kindora (opens in new tab) is an AI-powered platform built by a nonprofit executive who used Claude Sonnet to build a desperately-needed tool for intelligently matching charities with funders. After filtering thousands of matches down to the few worth pursuing, Kindora's MCP connector lets nonprofits access its prospecting tools directly within Claude.
- Wordsmith (opens in new tab) was founded by a lawyer-turned-CTO to provide reliable AI-powered legal technology for in-house legal teams. Claude is the reasoning engine for Wordsmith's contract review, agreement drafting, and document review capabilities, and the startup's engineering team uses Claude Code for building and evolving the platform itself.
Startup support and opportunities
- Anthropic Startups Program: (opens in new tab) For startups working with Anthropic's VC partners, the program provides free API credits, the highest tier of publicly available rate limits, and invitations to exclusive founder events and workshops.
- Claude community: (opens in new tab) Forums and community spaces for builders.
- Live learning resources: (opens in new tab) Conferences, webinars, livestreams, and recordings.